Loading

Code execution: Claude runs the code it writes

Lesson 58 min
Loading

Code execution: Claude runs the code it writes

SummaryTranscript

Code execution lets Claude write Python, run it on Anthropic's side, and answer from what it prints.

The demo in this video was recorded in September 2026. It ran on Claude Sonnet 5 (claude-sonnet-5). Results may differ on newer models.

Some questions need math across many files. That's a job for code.

Take Meridian, a fictional engineering consultancy. It has 12 CSV files, one for each pump station, and each file holds a year of flow readings. It wants to know whether any station ever went over its design capacity, and if so, when.

Code execution is how Claude does that job. Claude gets a container where it can run the Python it writes and answer from what the code prints.

Add the tool to your request

Code execution is a server tool, a tool that runs on Anthropic's infrastructure. You write no handler for it, and your code sends back no tool_result.

Adding code execution takes one entry in your tools list. The date at the end of the entry's type is the tool's version, and Meridian uses code_execution_20260120. The current versions are listed in the Tool reference, so copy the type value from there.

Meridian keeps the list in a constant named TOOLS, and its request passes it as tools=TOOLS:

python
TOOLS = [{"type": "code_execution_20260120", "name": "code_execution"}]

As of October 2026, code execution runs on the Claude API, Claude Platform on AWS, the Claude models on Google Cloud that Anthropic manages, and Microsoft Foundry deployments hosted on Anthropic.

Put your files in the container

Claude's code runs in a container on Anthropic's side. Your files are still on your machine, so the container doesn't have them yet. Meridian's program gets them into the container in two steps:

  1. Upload each file with the Files API, which gives you back a file ID.
  2. Put that file ID in your message, in a container_upload block.

Meridian's program adds one container_upload block for each file, in the same message as its question. The files are then loaded onto the container, where Claude's code can open them.

Read Claude's answer

Your code sends one request and usually gets back the finished answer.

The API can pause a long-running turn and return a stop_reason of pause_turn. When it does, send the response's content back as an assistant message, with the same tools, and Claude continues.

Claude's answer for Meridian is that Station 7 went over its design capacity of 600 L/s twice, in April and May 2025. In the response, the answer comes after the commands Claude ran.

Put the program together

Meridian's program below adds the tool, puts the files in the container, and reads the answer. In the program, paths holds the 12 CSV files as pathlib.Path objects, and QUESTION holds Meridian's question.

Loading

Key takeaways

  • Code execution is a server tool. You add one entry to tools, and Claude's code runs in a container on Anthropic's side.
  • You upload each file with the Files API, then put its file ID in a container_upload block.