Loading

Computer use: Automate desktop software with no API

Lesson 79 min

Most companies have at least one app with no API at all. The tools from the earlier lessons can't reach it, because there's nothing for them to call.

Meridian, a fictional engineering consultancy, has one of these apps. It's an old drawing manager called PlotDesk, also fictional. Every Friday, one person spends the day clicking through the same screens to export PDF plot sets. PlotDesk has no API and no command line. It has only windows and buttons.

Computer use lets Claude operate PlotDesk through those windows and buttons, just as a person would, by looking at screenshots and deciding what to click and which text to type.

Meridian wants Claude to export today's PDF plot set for project MEG-2026-0142.

See who carries out each action

Through the API, Claude never connects to the desktop. All Claude produces is a response with tool calls in it. Your program is the Python program that calls the Messages API. It carries out each action on the desktop and sends back the result.

Here's the loop. Claude asks for a screenshot. Your program takes one and sends it back as an image. Claude looks at it and sends the next action, such as a click at given coordinates or some text to type. Your program carries out the action, and the loop repeats until the task is done. It's the tool loop you already have, except that some of the results are screenshots.

Meridian's whole export took seven actions.

Claude's actionWhat happened
screenshotClaude finds the PlotDesk window
left_clickOn the Project number field
typeMEG-2026-0142
left_clickOn Open
screenshotPlotDesk shows the project: Pump Station Replacement, 22 sheets
left_clickOn Export PDF
screenshotThe status bar reads "Exported MEG-2026-0142_plots.pdf"

Run the desktop in a dedicated container

Claude acts on whatever is on the screen. Text in a web page or an image can override your instructions or lead Claude into mistakes. To limit how much harm one wrong action can do, give the desktop a dedicated container or virtual machine that holds only what the task needs. Set it up this way:

  • Each session gets a dedicated container.
  • The container holds no credentials and no directories mounted from the host.
  • The container can reach only the network hosts the task uses.

Your program and your API key stay outside the container.

Write the actions, and let the SDK run the loop

The Python and TypeScript SDKs have a class called the computer toolset. You subclass it and write one method for each action the task needs. The class builds the toolset's tools entry for you and is in beta. In Python, it needs version 1.12.0 or later of the SDK.

Meridian implements three of the toolset's actions: screenshot, left_click, and type. Any action you don't implement is sent to the API as disabled.

Each method is one line that hands the work to backend. That's your own wrapper around whatever controls the desktop, such as a VNC client or xdotool. This minimal VNC example in Python and TypeScript is a good place to start, but it isn't meant for production.

Pass an instance of your class in tools, along with the prompt. Tool Runner, an SDK helper, runs the loop for you until Claude replies without a tool call.

As of October 2026, this toolset is available on the Claude API and on Claude Models on Google Cloud (Google managed). Amazon Bedrock, Microsoft Foundry, and Claude Platform on AWS have the earlier beta tool versions. Those take a different tools entry and a beta header, a request header that turns on a beta feature.

Have a person approve clicks and typing

When you create the instance, pass a function called confirm. The SDK calls it before every action. If it returns True, the action runs. Anything else refuses the action, and Claude is told that a person turned it down.

confirm sees the action and its input, but not the screen. A person watching the desktop can see what sits at the point Claude wants to click. So Meridian approves screenshots automatically and sends every click and every type action to its operator, the person watching the desktop.

Here's Meridian's program. Three names in it come from Meridian's own code, not the SDK: backend, ask_operator, and TASK. ask_operator shows the operator the action and returns their answer, and TASK holds the prompt.

Loading

Decide when computer use fits

Every screenshot stays in the conversation, so each step costs more than the one before. So when the software has an MCP server (a service that offers its functions to Claude as tools), an API, or a command line, use that instead. Computer use is for software that has none of these, like PlotDesk.

If the task stays inside web pages, the browser use tool is the closer fit. It reads and acts on the page itself and needs no full desktop.

Key takeaways

  • Claude asks for actions, and your program carries them out.
  • The desktop runs in a dedicated container for each session.
  • You implement only the actions the task needs.
  • Meridian's confirm function sends every click and every type action to a person to approve.
  • Use a direct interface when one exists, and computer use when none does.