Claude Academy
Explore
Resources
Search
Loading
Explore
Resources
Courses
Quiz 1 of 1 · Tool use with the Messages API
Course quiz
Academy
/
Courses
/
Tool use with the Messages API
Tool use with the Messages API
Course quiz
Quiz
10 min
Loading
Previous lesson
Cut the cost of tool-heavy workflows
Next lesson
Start fixing your own tools
Quiz 1 of 1 · Tool use with the Messages API
Course quiz
Reliable calls
Creating tools that Claude picks
Strict tool use: Stop rejecting your own calls
Parallel and streamed tool calls
Parallel tool calling: Cut the latency
Streaming tool calls: No more frozen spinners
Tools Anthropic provides
Code execution: Claude runs the code it writes
Web search: Answers from the sites you trust
Computer use: Automate desktop software with no API
Costs of tool-heavy requests
Cut the cost of tool-heavy workflows
Quiz and next steps
Course quiz
Quiz
Start fixing your own tools
Completion badge