Loading

Parallel tool calling: Cut the latency

Lesson 310 min
Loading

Parallel tool calling: Cut the latency

SummaryTranscript

Claude can ask for several tools in one response, and your code can run them together. The video checks a job site for Meridian, a fictional engineering consultancy. One tool call at a time takes 19.9 seconds, while parallel tool calls take 10.8.

The demo in this video was recorded in September 2026. It ran on Claude Sonnet 5 (claude-sonnet-5). Results may differ on newer models.

Running tool calls one at a time makes your user wait for each one in turn.

When the tools that Claude wants don't depend on each other, it can ask for them all in one response. Claude does this by default, so your loop has to handle every tool call and send a result back for each one.

Three tool calls in one response

Parallel tool use means one response holds several tool_use blocks.

Meridian has a Python script that checks whether a job site is ready for fieldwork. The site check needs three lookups that don't depend on each other: the project's status, the weather at the site, and the state of the permit.

Here is Claude's response to Meridian's site check, with one tool_use block for each tool it wants.

json
{
  "role": "assistant",
  "stop_reason": "tool_use",
  "content": [
    {"type": "tool_use", "id": "toolu_01", "name": "get_project_status",
     "input": {"job_number": "MEG-2026-0142"}},
    {"type": "tool_use", "id": "toolu_02", "name": "get_site_weather",
     "input": {"site": "Riverside"}},
    {"type": "tool_use", "id": "toolu_03", "name": "get_permit_state",
     "input": {"permit_id": "P-88213"}}
  ]
}

The response's stop_reason is tool_use, and each tool call has its own id.

Run every tool call

A loop written for one tool call reads only the first tool_use block. It sends back one result, two tool calls never get theirs, and the API rejects the request. So collect every tool_use block in the response.

python
calls = [b for b in resp.content if b.type == "tool_use"]

Next, run those tool calls at the same time. Each lookup spends most of its time waiting on another system. Give each one its own thread, and the three waits overlap instead of adding up.

python
with ThreadPoolExecutor() as pool:
    results = list(pool.map(run_tool, calls))

run_tool runs one tool call and returns its result, and the next two sections build it.

Running tool calls at the same time is usually safe when they only read data and don't depend on each other, like Meridian's lookups. When tools change data, or must go in a set order, it might be better to run them one after another.

Send every result back in one message

Once the three tool calls have run, Claude is waiting for their results. Each result goes back in a tool_result block, and its tool_use_id holds the id of the tool call it answers.

python
result = {"type": "tool_result", "tool_use_id": call.id}

Every tool_use block gets one tool_result, and they all go in the next user message.

python
messages.append({"role": "assistant", "content": resp.content})
messages.append({"role": "user", "content": results})
A band at the top shows Claude's one response with three tool calls: toolu_01 get_project_status, toolu_02 get_site_weather, and toolu_03 get_permit_state. Below, the left panel, marked with a check, shows one user message holding all three tool results. The right panel, marked with a cross, shows three user messages holding one result each.

One user message with all three results keeps Claude calling tools in parallel.

If your loop sends each result in its own message instead, the conversation reads as if Claude had asked for one tool at a time. That is a common reason Claude makes fewer parallel tool calls.

Return an error result for a bad tool call

Running three tool calls at once means one can fail while the other two succeed. If your code raises an exception and nothing catches it, your loop stops, and the two good results are lost with it.

So send the failure back as a result. It's an ordinary tool_result with the error message as its content, plus is_error: true. The message should say what went wrong and what Claude should try next.

python
try:
    result["content"] = HANDLERS[call.name](**call.input)
except Exception as exc:
    result["content"] = f"{call.name} failed: {exc}"
    result["is_error"] = True

HANDLERS is a dict from tool names to the Python functions that do each tool's work. Each function returns a string, because a tool_result's content is a string or a list of content blocks.

Put the loop together

The snippets above fit into Meridian's loop below. The script has already set up client, tools, prompt, and HANDLERS.

Loading

Key takeaways

  • Run every tool call in a response, and run them at the same time when they don't depend on each other.
  • Send back one tool_result for each tool call, and put them all in one user message.
  • Don't send each result in its own message, because that reduces parallel tool use.
  • Send a failure back as a result with is_error: true, so one bad tool call doesn't stop the loop.